---
name: matter-workspace
description: Manage matter workspaces for multi-client practices — create, list, switch, close, or detach the active matter. Use when the user wants to create a new matter workspace, switch the active matter, list matters, archive a matter, or work at practice-level only without an active matter.
argument-hint: "<new | list | switch | close | none> [slug]"
---

# /matter-workspace

Practitioners work across multiple clients and matters. A matter workspace keeps one client or engagement's context separate from every other. This command manages those workspaces.

## Subcommands

- `/litigation-legal:matter-workspace new <slug>` — create a new matter workspace, run a short intake, write `matter.md`
- `/litigation-legal:matter-workspace list` — list matters with status and active flag
- `/litigation-legal:matter-workspace switch <slug>` — set the active matter
- `/litigation-legal:matter-workspace close <slug>` — archive a matter (move to `~/.claude/plugins/config/claude-for-legal/litigation-legal/matters/_archived/`, never delete)
- `/litigation-legal:matter-workspace none` — detach from any active matter, work at practice-level only

Note: `/litigation-legal:matter-briefing [slug]` (no subcommand) is a separate command that produces a briefing on a specific matter — useful for in-house portfolio review. Matter workspace management lives here.

## Instructions

1. Read `~/.claude/plugins/config/claude-for-legal/litigation-legal/CLAUDE.md` — confirm the `## Matter workspaces` section is populated. If `Enabled` is `✗`, tell the user: "Matter workspaces are off — you're configured as an in-house practice with one client, so the plugin works from practice-level context automatically. If you actually work across multiple clients, re-run `/litigation-legal:cold-start-interview --redo` and select a private-practice setting. Otherwise, you don't need `/matter-workspace` at all." Don't error — the disabled state is the expected one for in-house users.
2. Follow the workflow and reference below.
3. Dispatch on the first token of `$ARGUMENTS`:
   - `new` → run the intake interview, write `~/.claude/plugins/config/claude-for-legal/litigation-legal/matters/<slug>/matter.md`, seed `history.md` and `notes.md`.
   - `list` → enumerate `~/.claude/plugins/config/claude-for-legal/litigation-legal/matters/*/matter.md`, print a table, mark the active matter.
   - `switch` → update the `Active matter:` line in the practice-level CLAUDE.md.
   - `close` → move `~/.claude/plugins/config/claude-for-legal/litigation-legal/matters/<slug>/` to `~/.claude/plugins/config/claude-for-legal/litigation-legal/matters/_archived/<slug>/`, log the close date in `history.md`.
   - `none` → set `Active matter:` to `none — practice-level context only`.
4. Show the user what changed and confirm before writing.

## Notes

- The skill never reads across matters unless `Cross-matter context` is `on` in the practice-level CLAUDE.md.
- Archiving is not deletion — closed matters remain readable for retention/conflicts purposes.
- Slugs are lowercase with hyphens. If a slug is reused across archived and active, the archived one is preserved under `_archived/<slug>/`.

---

# Matter Workspace

Multi-client practitioners (private practice — solo, small firm, large firm) work across many matters. Context from one must not leak into another. This skill is the thin file-management layer that makes that true.

**Default state is off.** In-house users never see this — they run at practice-level only. Matter workspaces turn on at cold-start for private-practice users, or by editing `## Matter workspaces` in the practice-level CLAUDE.md. If `Enabled` is `✗`, this skill does not run; the `/matter-workspace` skill explains the disabled state and suggests `/cold-start-interview --redo` for users who actually need matter isolation.

## Storage layout

All matter data lives under:

```
~/.claude/plugins/config/claude-for-legal/litigation-legal/
├── CLAUDE.md                       # practice-level practice profile
└── matters/
    ├── <slug>/
    │   ├── matter.md               # client, counterparty, matter type, key facts, overrides
    │   ├── history.md              # dated log of events, decisions, drafts, reviews
    │   ├── notes.md                # free-form working notes
    │   └── outputs/                # skill outputs for this matter (optional subfolder)
    └── _archived/
        └── <slug>/                 # closed matters — readable but not active
```

Slugs are lowercase with hyphens. Examples: `acme-msa-2026`, `zenith-renewal`, `vendor-xyz-nda`.

## Active matter is in the practice CLAUDE.md

The `Active matter:` line under `## Matter workspaces` in the practice-level CLAUDE.md is the single source of truth. Switching a matter edits that line. No separate state file.

## Subcommand logic

### `new <slug>`

1. Confirm slug is not already present in `matters/<slug>/` or `matters/_archived/<slug>/`. If reused, ask the user to pick a different slug.
2. Run the intake interview:
   - **Client** (the party we represent, or the internal business unit if in-house)
   - **Counterparty** (the other side — may be multiple)
   - **Matter type** (read the plugin's practice profile for typical categories; for litigation-legal: contract dispute | employment | IP | regulatory / investigation | product liability | class action | other)
   - **Confidentiality level** (standard | heightened | clean-team — heightened prompts extra care in cross-matter settings)
   - **Key facts** (2–5 sentences: what this matter is about, who the stakeholders are, what's at stake)
   - **Matter-specific overrides to the practice playbook** (e.g., "client requires 24-month LoL cap not 12", "counterparty is a strategic partner — relationship-preserving tone")
   - **Related matters** (slugs of any connected matters)
3. Write `matters/<slug>/matter.md` using the template below.
4. Seed `matters/<slug>/history.md` with a single "Opened" entry.
5. Create an empty `matters/<slug>/notes.md`.
6. Do **not** auto-switch to the new matter. Ask: "Want to switch to `<slug>` now? (`/litigation-legal:matter-workspace switch <slug>`)"

### `list`

Enumerate `matters/*/matter.md`. Read each file's front-matter or first few lines to extract status. Print a table:

| Slug | Client | Matter type | Status | Opened | Active |
|---|---|---|---|---|---|

Mark the currently-active matter with `*`. Include `_archived/*` under a separate "Archived" heading if any exist.

### `switch <slug>`

1. Confirm `matters/<slug>/matter.md` exists. If not, offer `/litigation-legal:matter-workspace new <slug>`.
2. Edit the `Active matter:` line in the practice-level CLAUDE.md to `Active matter: <slug>`.
3. Show the user the matter.md summary so they can confirm they're on the right matter.

### `close <slug>`

1. Confirm `matters/<slug>/` exists.
2. Append a "Closed" entry to `matters/<slug>/history.md` with today's date.
3. Move `matters/<slug>/` → `matters/_archived/<slug>/`.
4. If the closed matter was the active matter, set `Active matter:` to `none — practice-level context only`.

### `none`

Set `Active matter:` in the practice-level CLAUDE.md to `none — practice-level context only`. Confirm with the user.

## `matter.md` template

```markdown
[WORK-PRODUCT HEADER — per plugin config ## Outputs — differs by role; see `## Who's using this` in the practice-level CLAUDE.md]

# Matter: [Client] — [short description]

**Slug:** [slug]
**Opened:** [YYYY-MM-DD]
**Status:** active
**Confidentiality:** [standard / heightened / clean-team]

---

## Parties

**Client:** [name]
**Counterparty:** [name(s)]

## Matter type

[vendor MSA | customer agreement | NDA | SaaS subscription | amendment | renewal | other — with one-line rationale]

## Key facts

[2–5 sentences. What this matter is about. Who the stakeholders are. What's at stake. What makes it different from the default playbook.]

## Matter-specific overrides

*Any deviation from the practice-level playbook that applies to this matter and only this matter.*

- [e.g., "LoL cap: client requires 24 months, not house standard 12."]
- [e.g., "Tone: relationship-preserving — counterparty is a strategic partner."]
- [e.g., "Governing law: must be English law, not Delaware."]

## Related matters

- [slug — one line why related]

## Notes on confidentiality

[If heightened or clean-team, describe why. Who may see matter files. Whether cross-matter context is permissible even if globally on.]
```

## `history.md` seed

```markdown
# History: [Client] — [short description]

Append-only event log. Most recent at top.

---

## [YYYY-MM-DD] — Matter opened

Intake completed. Slug: `[slug]`. Status: active.
[Any initial context worth preserving beyond matter.md — e.g., "Opened in response to inbound MSA draft from [counterparty]."]
```

## Cross-matter context

The practice-level CLAUDE.md has a `Cross-matter context:` flag. When it's `off` (the default), a skill working in matter A **never reads** files in `matters/B/` for any other `B`. Period. This is the confidentiality guarantee the setting exists to provide.

When it's `on`, a skill may read files across matter folders only when the user explicitly asks it to (e.g., "compare our position on liability caps across the last five vendor matters"). Even when `on`, the default is to load only the active matter unless the user asks for a cross-matter view.

## What this skill does not do

- **Run a conflicts check.** Conflicts are the practitioner's/firm's job; the intake captures what the user declares.
- **Enforce retention.** Closing archives a matter; it does not delete. Retention policy is out of scope.
- **Auto-route outputs.** The substantive skill decides where to write; this skill tells it *which folder* is active, not what to put in it.
- **Decide whether cross-matter is appropriate.** It reads the flag and obeys.
